Collaborate with Claude across Microsoft 365 apps
Collaborate with Claude across Microsoft365 apps
This lesson's video contains no spoken narration (screen demonstration with background audio only).
Key takeaways
- Claude lives inside the document. Claude shows up as an add-in inside Word, Excel, PowerPoint, and Outlook, working on the files and spaces you have open.
- One conversation can carry context across the apps. Build the analysis in Excel and hand it to PowerPoint to make the slide. Use the Word memo as the source for the draft Outlook reply.
- Claude in Cowork and Claude in M365 are different tools for different moments. Claude inside Cowork builds finished deliverables across many sources. Claude inside M365 is for refining, debugging, and shaping a file you're already working on — and for carrying context from that file into other documents you're building.
What Claude does inside each app
Excel. Analyze data, write formulas, debug #REF! errors and circular references, run scenario tests without breaking the model, build a sheet from a template, cite back to specific cells. The strongest move: "Pull the actuals from the Q3 sheet, compare them to the Q3 plan in the same workbook, and write the variance commentary in column F next to each line item."
PowerPoint. Read your slide master, fonts, and color scheme, then build slides that match. Generate native, editable charts (not pasted images). Operate on whatever slide you have selected. The strongest move: "Take the analysis I just did in Excel and turn it into a three-slide deck for the QBR, using our deck template."
Word. Draft, revise, and reformat in place. Work with comments and tracked changes. Pull context from connected sources to ground the draft. The strongest move: "Draft the executive summary based on the body of this memo and the source data referenced in the appendix."
Outlook. Triage incoming mail with context from the rest of your work. Draft replies that reflect prior threads, calendar context, and recent decisions.
Move work across the apps in one conversation
The cross-app move is where M365 plus Claude starts to feel different from working in any single app. You're not just working on one document — you're carrying its context into the next one.
- Outlook → Word. A client brief lands in your inbox. "Open the brief in Word and start the memo from our firm template." Word launches with the attachment open and the email thread already loaded in the sidebar. Claude already knows what the sender asked for.
- Word → Excel. Partway through the memo you need the numbers behind it. "Build the market-sizing model behind option 2." Excel opens, pulls the assumptions from the brief Claude just read in Word, and builds a multi-tab model with formulas you can inspect.
- Excel → PowerPoint. "Turn this into the steering-committee deck in the client template." The deck builds in your slide master with native, editable charts with the updated numbers from Excel.
- Back to Outlook. "Find 30 minutes with the team before Thursday." The invite drafts with the attendees and waits for you to click Send.
When to use M365 versus Cowork
A useful rule:
- Reach for Cowork when the work pulls from many sources and ends in a deliverable. Building the brief from twenty source files, pulling a report together from your CRM and three Slack channels, running a workflow on a schedule.
- Reach for Claude inside M365 when you're working in the Office files themselves — editing in place and carrying context from one app to the next.
Most real work uses both. Claude builds the first draft of the deck; you open it in PowerPoint and refine it with Claude in the slide. Claude pulls the data into the model; you open it in Excel and ask Claude to investigate the outlier you spotted. The two surfaces hand off cleanly — and the file is the file in both cases.
Try it now
First, install the Claude add-in for the Microsoft 365 app you use most. See Work across Excel, PowerPoint, and Word(opens in new tab) for setup and plan availability. Claude for Outlook has its own listing. See Claude for Outlook(opens in new tab) for setup. If add-ins are managed by your IT team, check with them.
Open one of the M365 apps with a real document you're working on this week. Try one move with Claude inside the app — refine a paragraph, debug a formula, build a slide from a passage in a Word doc. The first time you see Claude operating on the document you're staring at, the difference from chat-then-paste lands.
What’s next
You've now seen Claude at work on the desktop, in the browser, and inside the documents themselves. Module 4 turns to the parts of using Cowork that matter once you're handing it real work: working safely, making sure the things you build behave, and sharing them with your team.