Loading
In this lessonBy the end, you’ll be able to
  • Recognize the kinds of work Claude in Chrome unlocks
  • Use Chrome alongside Cowork on a real piece of work

Watch it work

Loading

Claude in Chrome brings AI where you're already working

SummaryTranscript

The video shows how Claude can work in Chrome to read, click, and navigate websites alongside you.

Key takeaways

  • Claude in Chrome is the bridge for tools that don't have a connector. For anything that lives in a browser, Claude can read and act on those pages.
  • Claude in Chrome and Cowork work together. Claude can gather info and take actions in the browser; it then takes the results and builds the deliverable back in Cowork. One conversation, both surfaces.
  • You stay in control. By default, Claude in Chrome asks before sensitive actions, and you can approve or deny each one.

What this unlocks

A few examples that matter in real work:

  • Internal dashboards. Your finance team's Tableau view, your sales ops Looker dashboard, the BI tool with the metric you check every Monday. Claude can pull the numbers, download them to your computer, and use that context for Cowork tasks.
  • Vendor portals and customer systems. The procurement portal that doesn't have an API. The CRM that's behind your single sign-on. The customer support tool where every ticket has to be triaged. Claude can navigate the portal, pull what you need, and act on it the way you would.
  • Web apps behind a login. Anything with a browser interface — even tools your team built — becomes scriptable. "Open the procurement system, find every PO from our top ten suppliers in Q3, and pull the line items into a spreadsheet."
  • Web research that ends in a deliverable. Open ten tabs, pull what's on each, and turn it into a brief — without copy-paste.

The pattern: any time you'd find yourself thinking "I'd love to give this context to Claude, but it lives on the web," Claude in Chrome is the answer.

Use it with Cowork

A real example: your team's customer health dashboard lives behind a login and doesn't have a connector. You want a one-page summary of every account showing yellow or red, by Friday.

In Cowork, you say:

Open the customer health dashboard in Chrome, pull every account showing yellow or red, and for each one, pull the past 30 days of activity from the customer's folder in Drive and recent threads in #customer-success in Slack. Build a one-page summary I can review before my Friday call.

Loading

Claude hands the browser steps to Claude in Chrome, takes the data back, pulls the supporting context from Drive and Slack, and builds the summary in your folder. One delegation, three sources of context.

A few watch-outs

  • You need to be signed in. Claude can't sign in to a tool for you. If the dashboard requires authentication, you log in once in your browser; Claude works in the session you're already authenticated in.
  • Be deliberate about what you give Claude access to on the web. Just like with connectors, Claude sees what you see — but on the open web, that includes anything you have access to. For sensitive sites, narrow what Claude can act on, and review the actions before approving them.

To find the latest setup guidance, see Get started with Claude in Chrome.

Try it now

Pick one task on your plate that lives in a browser-based tool that doesn't have a connector. Open Cowork, describe the task, and let Claude work in Chrome, then hand off insights to Claude in Cowork.

What’s next

In the next lesson, you'll see Claude show up inside the M365 apps where a lot of work actually lands — Word, Excel, PowerPoint, and Outlook.