Loading

Skills: Teach Claude Cowork your way

Lesson 710 min
In this lessonBy the end, you’ll be able to
  • Define a skill and explain how Claude uses one
  • Recognize the four building blocks a skill can include
  • Build a skill from one of your own recurring processes

What a skill actually is

Loading

A skill is a reusable playbook — a folder of files and resources — that teaches Claude how to do a specific kind of work the way you'd want it done. When you start a task that matches the skill, Claude loads the playbook and follows it.

Skills are automatically used during the task right when you need them. You don't have to invoke them by name; Claude notices when a task matches a skill you have installed and loads it automatically. You can also be explicit ("use the board memo drafting skill") when you want to.

What’s inside a skill

A skill is more than a long instruction. The four kinds of files a skill can include — and how they work together — are how you encode a real process well enough that Claude can run it like your team would:

  • Instructions (the SKILL.md file). The brief that tells Claude what the skill does, when to use it, and how to do it. Write it the way you'd write a runbook for a new colleague — specific enough that they can do the work.
  • Assets. Logos, brand templates, slide masters, fonts. The raw materials the skill uses to produce real-looking output.
  • References. Examples of good output, style guides, clause libraries, the past work you'd hand a new teammate as the bar to match. References are how Claude learns what "good" looks like for this kind of work.
  • Scripts. Small pieces of code Claude can run for the parts of the process that should happen the same way every time — a variance calculation, a structured comparison, a chart formatter, a doc reformatter.

A skill can use any combination of these. Some skills are just a SKILL.md file with instructions, and that's perfectly fine for some processes. Others have a SKILL.md plus a brand asset folder. Others have all four. The mix follows the work: include what needs to be included, nothing more.

Below are three examples of skills. Click through each to get a sense for their application and makeup.

Loading

This is what makes skills so useful for codifying how your team works. Cowork is a coworker that can act on your behalf — and skills are how you get it to do the work the way it should be done. The instructions tell it what to do; the assets give it the raw materials; the references show it what good looks like; the scripts let it run the repeatable parts the same way every time.

Build a skill with Claude

The fastest way to build a skill is with Claude.

Start a new conversation (select Cowork if you see the option) and say something like:

I want to build a skill for [the recurring process you're tired of re-explaining]. Walk me through what you need to know.

Claude will ask a few questions: what the skill should do, when it should trigger, what good output looks like, what resources it should use to inform the skill. Answer as specifically as you can — point at real examples of the work, real templates, real prior outputs. The output is a skill folder with the SKILL.md and any assets, references, and scripts the skill needs, ready to install.

Once it's installed, you can find it in your skills. If you want to make any changes to the skill, you can just provide Claude with the correction and ask it to update the skill. "Add a step that flags any deal over $100K that slipped two stages — that always matters." Claude updates the skill, and you save it to keep the change.

Skills work the same way inside any conversation, including conversations inside a project. So a skill you build for variance analysis will show up whenever variance analysis is the task — whether you're working in your default Cowork session or inside a specific finance project.

Lesson reflection

Think of one process you repeat — a report you run, a format you always use, a checklist you follow. Jot it down. That's your first skill candidate. You don't need to build it now. Come back and build it with Claude when you have time.

What’s next

Skills package your specific workflows so anyone on your team can run them and get the same quality result. Plugins bundle several skills and connectors into one installable package built around a job. That's the next lesson.