Loading
In this lessonBy the end, you’ll be able to
  • Give Claude a place to work: a folder on your computer in the desktop app, or a project
  • Connect the apps where your work lives
  • Recognize what Claude asks before doing — and what it doesn't — so you can hand off work with confidence

Get set up

You can use Cowork in the Claude desktop app, on the web, or in the Claude mobile app. This lesson uses the desktop app, because that is where Claude can work directly with files on your computer. If you don't have it yet, install it from claude.com/download, open it, and sign in; you'll need a paid Claude plan. The Help Center's Get started with Claude Cowork article walks through setup step by step.

Pointing Claude at a folder

From the message box, add a folder on your computer. This is the single most important setup choice you'll make for each new task, because the folder is where the work lives. Claude reads every file inside (Word docs, Excel files, PDFs, PowerPoints, whatever's there) and saves finished outputs back to the same location.

Choose a folder that's scoped to one project or stream of work. Claude doesn't need access to your entire documents folder, just the one that includes the files it needs for the task. See the interactive below for an example.

Loading

The folder is where Cowork has read AND write access. It can open your files, edit them, create new ones, and organize them. That's what makes a working folder different from attaching files to a message: Claude doesn't only read what's there, it saves finished work back to the same place.

Pick a real folder with the right context. Cowork works best when the folder has the context for what you're doing — the source materials, the relevant documents, the templates.

Cloud-based files behave differently. What a cloud connector lets Claude do varies. Some are read-and-search only. Others can also act on files: Google Drive can create, share, move, and trash files, and M365 can create and update files when its write tools are on for your account. To confirm what your connectors can do, check each connector's description when you enable it. Your working folder is where Claude edits your files directly, so that's where documents get built and revised. When the files live on your computer, start the task from the desktop app; a task started from the web or your phone can reach your connectors but not your local folders.

Adding connectors

Connectors are how Claude reaches into the apps where your work already happens — your email, your calendar, your team messaging tool, your CRM, your cloud storage. You set them up once and then you can toggle off/on the connectors you need for each task from the + menu in the message box.

Connectors most people set up first:

  • Email and calendar (Outlook via M365 or Gmail) — for pulling context out of meetings, drafting follow-ups, finding past threads
  • Messaging (Slack or Teams via M365) — for searching channel history and synthesizing what your team has said
  • Cloud storage (SharePoint or OneDrive via Microsoft 365, Google Drive, Box) — for accessing documents that don't live on your local machine
  • CRM and project tools — Notion, HubSpot, Salesforce, Asana, Linear, and others, depending on what your team uses and where your real data lives

Once a connector is on, you reference it naturally in your prompts. "Check what the team said in Slack about the launch" or "find the customer follow-up email from last quarter" — Claude knows where to look.

Try this interactive below to see the power of connecting Claude to your work.

Loading

A note for tools that don't have a connector: for internal dashboards, vendor portals, or web apps behind a login, Claude in Chrome is the bridge. It's a browser extension that lets Claude read and interact with pages directly. We'll cover it in Module 3 — for now, just know that "no connector" doesn't mean that the data is out of reach. (Note that Claude in Chrome may not be available on some enterprise plans.)

The permissions model

When you pick a folder, you're automatically authorizing Claude to read and write in it. When it comes to the tasks inside that folder, Cowork has two permission modes. In the default — “Ask before acting” — Claude pauses for your okay before each action that touches the outside world: sending an email, posting a message, sharing a file. In “Act without asking,” it doesn't pause for those, so only switch to it for tools and tasks you trust. One thing is constant in both modes: Claude always asks before permanently deleting a file, and that prompt can't be skipped.

Loading

The point of all of this: you can hand Claude a substantial piece of work, knowing it won't take an action that surprises you. That's what "delegating, not just chatting" actually feels like — and it only works because the permissions model is doing real work in the background.

Try it now

The best way to understand this is to do it. Delegate one small task before you move on — both to confirm your setup works and to feel what Cowork is like.

Step 1 — Pick a folder with real work in it. Point Claude at an actual project: a client account, a deliverable you're in the middle of, a folder you'd be working in this week anyway. If you'd rather not point Claude at the live folder just yet, copy the contents into a new folder and use that. Just make sure to use real material, not toy files. Cowork is only as useful as the context it has, and the goal here is to feel that.

Step 2 — Connect one app. Start with the one where most of your work context lives. For many users, email and cloud storage (e.g. Google Drive, Box, M365) are the highest-value first connectors.

Step 3 — Ask Claude to summarize the contents of the folder. Something like:

Take a look at everything in this folder and write me a brief on what you've learned — what's in the folder, how the documents relate to one another, any surprising insights, or other information you think would be pertinent to share.

Step 4 — Read the brief and check it against your own knowledge. What did Claude catch that you might have missed? What did it miss or get wrong? What surprised you?

What’s next

In the next lesson, you'll learn how to recognize the work in your day-to-day that is best suited for Cowork — the patterns to look for, and how to map your own workflows to them. By the end of it you'll have a specific task picked out and ready to delegate.