Loading

Standing context: Global instructions and projects

Lesson 615 min
In this lessonBy the end, you’ll be able to
  • Set global instructions so Claude starts every session already knowing how you work
  • Decide when a piece of work belongs in a project
  • Choose between the three ways to start a project

Onboard your new collaborator

When memory is on, Claude remembers things from your conversations on its own, and that memory also applies in Cowork tasks when they run remotely. The context that reliably carries from task to task, though, is the context you set up deliberately: global instructions, which apply to every Cowork session, and projects, where Claude builds memory automatically from the conversations you have inside them. Most people start with global instructions and add projects as recurring work surfaces.

Global instructions: the brief that applies to every session

Global instructions are a standing brief. You write them once, in Settings, and Claude will reference them during every session — every chat, every scheduled task.

To set them up:

  1. Open Settings in Claude, search for instructions, and select Instructions for Claude. If a separate field named Global instructions is also listed, use that one for Cowork tasks.
  2. Write your brief and save.

What to put in it: who you are and what you do; the shorthand and acronyms you use (so Claude doesn't have to ask what "the QBR deck" is); and how you like output delivered (format, length, tone, etc.). The interactive below shows a few worked examples based on different roles.

Loading

Your global instructions don't need to be complete on day one. As you work with Cowork more, you'll notice corrections you keep giving ("share the bottom line up front in your responses" or "don't use Oxford commas") — those are global-instruction candidates.

Projects: a scoped workspace for a stream of work

Global instructions cover you. Projects cover what you're working on.

A project is a workspace tied to a specific stream of work — a customer, a recurring deliverable, a launch. Inside the project are three things you can set up and one that Claude builds for you:

  • Instructions — like global instructions, but scoped to this project. ("This project is for our weekly transformation team meetings. The purpose is to gather data from across the organization and distill it into a slide deck each week.")
  • Scheduled tasks — recurring runs you've set up that belong to the project: the Friday status pull, the pre-meeting brief, the end-of-month rollup. You set these up from a conversation inside the project, and they run with the project's context every time.
  • Context — one or more folders or links Claude should work from. Every conversation in the project has access to them.
  • Memory — what Claude learns from the conversations you have inside the project. This builds up over time as you work; you don't write it.

That last one is the difference projects make. Outside of a project, each session starts fresh apart from your global instructions and, in tasks that run remotely with memory on, what Claude remembers on its own. Inside one, every conversation adds to what Claude knows about that work, so the next task opens with the client's situation, last week's decisions, and what's still open already in hand.

Review the examples below to get a sense for the makeup of a Cowork project.

Loading

Some streams of work that are good for a project:

  • A client or account. The folder of meeting notes and deliverables, and the standing instructions for the account. Every meeting prep, follow-up, and review draft happens inside the project, and Claude picks up the relationship as it goes.
  • A recurring deliverable. The monthly report, the quarterly review, the weekly leadership update. Each new cycle is a new conversation inside the same project that automatically builds on the insights from the last time.
  • A launch or initiative. The redesign, the migration, the new program rollout. Briefs, decisions, status updates — the whole thread of the work in one place until it ships.

Three ways to start a project

There are three ways to create a project, depending on where the materials already live:

  • From scratch — start empty, add instructions and context as you go.
  • From an existing folder on your computer — point the project at a folder you already work out of. The folder becomes the project's working directory.
  • From an existing project — if you've already built up a project in your conversations with Claude, start from it so its instructions and knowledge carry over.

To create one, click Projects in the sidebar, then New project, and choose whichever option makes the setup easiest for you. You can change the working folder, instructions, and connectors at any time.

Try it now

Put both layers in place — global instructions for you, and one project for a stream of work you're in right now.

  1. Write a first-pass global instructions block. Don't overthink it — just start with a few sentences.

    A useful starter:

    I'm a [role] at [company], working on [main 1–2 streams of work]. Here are some common [acronyms/shorthand] you need to know. Most of my deliverables are [docs, decks, briefs, models — whatever]. I want updates and briefs concise — lead with the recommendation, keep background to one paragraph. I like to review the .md previews before creating the final document file.

  2. Create a project for one stream of work. Pick something recurring — a customer account, a monthly deliverable, a current initiative. Point it at the folder where the materials already live, or start fresh if there isn't one yet.

What’s next

In the next lesson, you'll meet skills — how to teach Claude the processes you and your team rely on, so the way you do specialized work happens automatically.