Loading

Best practices for working safely

Lesson 119 min
In this lessonBy the end, you’ll be able to
  • Set up your workspace so the important stuff stays protected
  • Write prompts that don't leave room for the wrong action
  • Recognize the moments when "stop and think" matters more than speed

Your part in working safely with Cowork

You already know from Lesson 2 that Claude always asks before deleting, and — in the default permission mode — before sending or sharing too. That's the floor. This lesson is what you bring on top — the pre-emptive moves that keep an autonomous tool with file, app, and connector access from doing something you didn't intend.

Set up so mistakes can't reach what matters

The single highest-leverage move is the folder you point Claude at. It's the boundary for what Claude can read, write, and (with your confirmation) delete.

  • Use a dedicated working folder, not a catch-all. Pointing Claude at Documents, Downloads, or Desktop is the equivalent of letting a new colleague rummage through every file you have. Make a folder for the work. Move (or copy) in what's needed. Point Claude there.
  • Back up anything irreplaceable before you start. If a file matters and a fresh copy can't be regenerated — old client deliverables, contracts you can't get re-issued, anything you'd be sorry to lose — make sure a copy lives somewhere Cowork can't reach. Cloud backup, a separate folder, a drive that isn't connected. Claude won't delete without asking, but the cost of clicking through the wrong confirmation is the cost of the file.
  • Test new workflows on copies first. For example if you're building a scheduled task that'll run every Friday, the first run goes against a copy of the data. Once you've seen it behave, point it at the live folder.

Write prompts that leave no room for the wrong action

How you ask matters as much as what folder you point at.

  • Be specific about destructive verbs. "Cut the section" can be read as "remove from view" or "delete from the file." "Update the file" can mean "rewrite it" or "add to it." If the wrong reading would be irrecoverable, name what you mean: "Remove the section from the draft, but keep the file." "Add a new appendix; don't rewrite the existing sections."
  • Name the bounds in the prompt. "Only the 3 most recently updated files in this folder." "Only contracts that closed in Q3." "Don't message anyone — draft only." This narrows what Cowork is doing and gives you a clear line for spotting drift.
  • Use scheduled tasks for drafts initially. Scheduled tasks run while you're not watching. Until you're confident that the task runs the way you need it to, prompt it to draft for your review rather than send on your behalf.

In the moment: the three checks that catch the rest

Read the plan once it has been made. When Claude starts a task, it lays out what it's going to do in the progress tab. Skim it. Consider: does the plan make sense? are the steps in the right order? is it using the right sources? Redirect as necessary.

Watch for unexpected patterns. You don't need to validate every command. But if Claude is touching files or sites you didn't mention, or scope is creeping past what you asked for, stop the task. "Something feels off" is a real signal — pay attention to this.

Approve confirmation prompts deliberately. Stay in “Ask before acting” for anything that sends, posts, or shares — and when a confirmation prompt does appear, read it. Most mistakes don't happen because the safeguards failed; they happen because someone clicked through a confirmation that wasn't quite the action they intended. The dialog exists because the action matters — treat it that way.

When Cowork isn't the right tool

A short list:

  • Regulated workflows that need an audit trail. Cowork activity isn't captured in audit logs or data exports; the Compliance API does return Cowork session transcripts, but only for Claude Enterprise organizations.
  • Anything you wouldn't trust a smart, quick colleague to do unsupervised. Sending the legal doc to a counterparty, posting the public announcement, pushing a customer-facing change. Claude can prepare; you ship.
  • Highly sensitive personal data outside the boundary your IT team has explicitly approved.

Go deeper

Use Claude Cowork safely is a valuable resource for learning what to do — and not to do — when working with Claude in Cowork. It covers the rest of what warrants more thought so that you understand the built-in guardrails and what you remain responsible for as Claude acts on your behalf.

Lesson reflection

Review the interactive below to get a sense for how to work safely with Cowork.

Loading

As you think about the tasks you're going to hand to Cowork:

  • Which folder would you point Claude at — and is there anything inside it that shouldn't be reachable, or anything irreplaceable that needs to be backed up first?
  • Is there a destructive verb in the prompt you'd write that you'd want to be more specific about?

What’s next

In the next lesson, you'll learn how to make sure the skills and plugins you build actually behave — using lightweight evals to check their output before you rely on them or share them with anyone else.