Loading

Plugins: Encode your team's expertise

Lesson 815 min
In this lessonBy the end, you’ll be able to
  • Define a plugin and what it bundles together
  • Recognize the two shapes plugins take
  • Install or customize a plugin against a real piece of your work

Watch what a plugin unlocks

Loading

Cowork and Plugins: Helping enterprises move faster

SummaryTranscript

The video shows what changes when a team's workflow stops being one person's playbook and becomes a shared toolkit anyone can install.

Key takeaways

  • A plugin is a packaged set of skills built around a job. Where a skill is one playbook, a plugin is several — skills, plus the connectors and subagents they depend on. (A subagent is a purpose-built helper a skill can spin up to handle one part of the work in its own context — e.g., a research subagent for a research step, a drafting subagent for a drafting step.)
  • Plugins teach Claude your team's way of working. Install a finance plugin and Claude knows the way your team analyzes equities. Install a legal plugin and it knows your contract playbook. The expertise travels with the install, not the person.
  • Anthropic publishes plugins for common roles — finance, legal, sales, marketing, customer support, product management, and more. You can install one off the shelf, customize it, or build your own.

Two kinds of plugins

Plugins come in two flavors — both useful, both common.

Shape 1: An end-to-end process bundled together. When the work has many sequential steps, you can package the skills for each step into a plugin so the whole process runs as one. For example, a monthly-close plugin might include separate skills for pulling the actuals, building the variance table, and drafting the board memo — each one a step in the larger workflow. Anyone on the team installs the plugin and gets the entire process the way you do it.

Shape 2: A team's most-used skills bundled together. This is great for a set of recurring jobs the team does. You can bundle the most important ones into a single plugin. For example, a finance plugin might include separate skills for variance analysis, financial modeling, investment-memo drafting, and quarterly reports. They aren't dependent on each other — they're just the skills the team reaches for most. Bundling them means new teammates install one thing and have the team's whole toolkit.

Explore the interactive below to see the different shapes of plugins.

Loading

The shape that matters in either case: a plugin is a package built around workflows. "Renewal prep for our customer success team" is a plugin. "Equity research for our fund" is a plugin. "The monthly board cycle for the CFO's office" is a plugin.

Install a plugin from the Anthropic marketplace

Anthropic publishes plugins for the most common roles in knowledge work, each one built and maintained as a starting point you can use as-is or shape to your team. Find them in Customize → Plugins in Cowork. Browse for the plugin that matches your work, click Install, and approve the connectors the plugin uses. The plugin's skills become available immediately.

Customize a plugin to fit your team

A plugin from the marketplace is a strong default, not a final answer. The skills and connectors inside use a generic version of the workflow; your team has its own templates, definitions, and steps. You can shape any installed plugin to match.

After you've installed the plugin, go back to Customize → Plugins → [Plugin name] and click Customize. This opens a new Cowork task where you and Claude work together to tailor the plugin. You can add a starter prompt by directing it to specific assets, sharing context, or uploading the examples you want it to use as a base. Claude will then update the plugin to be true to your team's context.

For example, you could say something like:

Here are our last three red-lined NDAs. Update the /nda-triage skill in this plugin so the format and tone match these.

Claude adapts the plugin in place. The more you shape it to your team's actual work, the more leverage it produces.

Build your own plugin

If your team has a workflow that doesn't fit any existing plugin, you can build one by working with Cowork. It will bundle the skills the workflow needs, include any connectors it depends on, and package it for easy installation into your instance of Cowork.

Most teams start small. One skill for the most repetitive task. Then another. By the time it has three or four skills and the connectors that matter, it's a plugin worth sharing — and you'll learn how to share it with your team in Lesson 13.

Your admin may have already published plugins for your organization — check the Directory (Customize → Plugins) before you build anything yourself.

Try it now

Let's find the plugins that fit your work. In a new Cowork conversation, type:

/setup-cowork

The skill starts a short interview. Claude asks about the type of work you do, then suggests a plugin that would work best for your needs. You can easily add the plugin right from chat and test it out in the conversation. Once installed, customize it for your team.

What’s next

You've now made Cowork yours for one piece of your work. The next module is about extending Cowork beyond the desktop — into your browser, and into the M365 apps where a lot of the work lands.