Claude Academy
Explore
Webinars
Loading
Quiz 1 of 1 · Introduction to Claude Cowork
Quiz on Claude Cowork
Academy
/
Courses
/
Introduction to Claude Cowork
Introduction to Claude Cowork
Quiz on Claude Cowork
Quiz
8 min
Loading
Previous lesson
Wrap up and next steps
Up next
Completion badge
Quiz 1 of 1 · Introduction to Claude Cowork
Quiz on Claude Cowork
Meet Claude Cowork
What is Claude Cowork
Setting up Claude Cowork
What Claude Cowork can do for you
Hand Claude Cowork your first task
Make Claude Cowork yours
Get better results faster
Standing context: Global instructions and projects
Skills: Teach Claude Cowork your way
Plugins: Encode your team's expertise
Use Claude wherever you work
Claude in Chrome
Claude for Microsoft 365
Sharing and safety in Claude Cowork
Best practices for working safely
Validating skills for plugins
Share what you build with your team
Wrap up and next steps
Check your understanding
Quiz on Claude Cowork
Quiz
Completion badge