Loading

Share what you build with your team

Lesson 138 min
In this lessonBy the end, you’ll be able to
  • Explain how plugins get distributed across an Enterprise organization
  • Apply a few good habits for keeping a shared plugin healthy over time

Scaling workflows across your team

By this point, your team has a handful of skills that have earned their place. They started as someone's personal way of working, they've been run through evals, and they hold up on more than one person's use cases.

When you want to scale those across the whole team efficiently, you bundle them into a plugin — you covered how in Lesson 8. This lesson is about the next step: getting that plugin to everyone who needs it.

Distributing a plugin in your organization

Inside a larger company, the recommended way to share a plugin is through your organization's private marketplace — a catalog of company-approved plugins that an admin manages.

In practice, distribution is a hand-off. You bring the plugin to whoever owns the marketplace for your org — that might be a team lead, an enablement or operations owner, or IT — and they publish it. When they do, they choose how it lands for everyone else:

  • Available to install — it appears in the company Directory and people can install it if they want it.
  • Installed by default — it's already installed for everyone; they can turn it off.
  • Required — it's installed and stays on; useful for things like compliance checks that everyone needs to run the same way.

From your teammates' seat, the plugin simply shows up in their Directory labeled as coming from your company, alongside the public Anthropic ones. They can use it and turn it off (unless it's required), but they can't edit it — updates flow from whoever maintains it.

What this looks like for you depends on what your admin has set up. Some organizations have a marketplace running and a clear owner to hand things to; others haven't set one up yet. Use the interactive below to find your situation and the right next step.

Loading

Match what you see in your org to the distribution path that fits — and who to talk to if the marketplace isn't live yet.

Habits worth keeping

A short set of practices that prevent a shared plugin from quietly going stale:

  • One owner. Every shared plugin has a named person who reviews changes, runs the evals after edits, and decides when to update or retire it.
  • Evals before every publish. Treat the eval loop as the gate — if the cases you care about don't hold up after a change, don't push it to everyone.
  • Name skills and plugins specifically. "meeting-prep" may collide with three other meeting-prep skills across your organization's plugins directory. "sales-customer-renewal-prep" won't.
  • Set a review rhythm. Quarterly is a reasonable starting point to look at what's installed, what's actually getting used, and what's gone stale. Retire what nobody runs and make amendments where people have identified opportunities for improvement.

Lesson reflection

Think about the skills you and your immediate teammates rely on most in Cowork today.

  • Which two or three would be the first candidates to bundle into a team plugin?
  • Who in your organization is the person you'd bring that plugin to — the one who could get it onto the marketplace?

If you don't know the answer to the second question yet, that's your real next step.

What’s next

In the final lesson, you'll get a quick recap of the arc you've just been through and the next moves to keep the momentum going.