Loading

Hand Claude Cowork your first task

Lesson 425 min
In this lessonBy the end, you’ll be able to
  • Walk a Cowork task end-to-end: through delegation, mid-task steering, and final review
  • Respond to Cowork's clarifying questions in a way that produces better output
  • Course-correct when Claude heads in the wrong direction

Watch one go end-to-end

Loading

Hand Claude Cowork your first task

SummaryTranscript

This video walks through a single, real piece of work from delegation to deliverable: the prompt, the clarifying questions Claude asks, the moment the user reroutes mid-task, and the finished result at the end. Notice the rhythm — it's less like prompting a chatbot and more like briefing a smart colleague who's about to disappear into a task and come back with something done.

Key takeaways

  • Claude asks before it commits. Most non-trivial tasks start with a clarifying question or two. The questions are how Claude closes context gaps before the work starts, not friction in the way.
  • You can steer mid-task. If Claude is heading in the wrong direction, jump in. You don't have to wait for it to finish and start over.
  • The finished deliverable is the artifact, not the chat. Claude makes changes to the files on your computer. Your job at the end is to review it the way you'd review a colleague's work.

Delegate your first task

You picked a task in previous lessons. Now is when it leaves your plate. Open Claude, choose where the context for the task lives (a folder on your computer if you're in the desktop app, otherwise a project), turn on any connectors that hold relevant context for the task, and write your prompt.

A good Cowork prompt does three things:

  • Names the deliverable. "A one-page brief," "a slide for the QBR," "a ranked list with notes per candidate." Specifics about format and length save you a regenerate.
  • Names the inputs. Which folder, which channels, which date range, which application. Cowork is only as good as the context you point it at.
  • Names additional specifics or nuances Claude would need to get the job done. "I want to see base, best, and worst case scenarios that also account for the 3 new locations we opened in Q3 last year." That sentence directs Claude on the type of output you're looking for, and provides key insights from your expertise that Claude might not see.

Build an example Cowork prompt in the interactive below.

Loading

If you're used to prompting a chatbot, this will feel like more upfront work — it is. The trade is that more of the back-and-forth happens upfront, before Claude starts, instead of across five rounds of "actually, can you also..."

Answer the clarifying questions

Claude asks questions to clarify any ambiguities about your objectives before it gets into the work. When you're chatting, you collaborate as you go — context shows up turn by turn. When you delegate to Cowork, Claude goes off and returns with a completed artifact. Anything that might trip it up — any gaps in its understanding — comes up through the questions before it dives in.

Most are easy: Claude presents a couple of options and you click the one that fits. If none of the options fit, you can answer in your own words.

Below are some examples of the questions you might receive from Cowork after submitting the prompt you built above.

Loading

Steer mid-task

Watch Cowork's plan and progress as it works. If it's going off-track — wrong source, wrong format, wrong tone — interrupt. You can also stop the run if it's substantially off, refine the prompt, and start again with what you've learned. Most people's instinct from chatting is to wait until the response is done and then regenerate. Resist that. Cowork is built for course corrections, and the cost of a redirect is low.

Steer the example task below and see how Claude responds.

Loading

Review the finished deliverable

When Claude is done, you can preview the file in the app. The file is also in your folder, so you can open it up and see it there.

Review it the way you'd read a draft from someone you trust but don't yet fully know — with your discernment turned on. Things to check, especially the first few times:

  • Does it meet the actual objective? Or did it produce something subtly different from what you asked for?
  • Are the facts accurate? If Claude references facts or figures, confirm they're correct by reviewing the source material. Start by asking Claude to identify the docs it pulled from, then check them yourself.
  • Does anything sound made up? A specific date, name, or quote that you can't trace to an input is a flag, not a feature.

If the draft is mostly right, tell Claude what to change rather than starting over. Claude remembers the conversation and edits faster than it regenerates.

If the draft is wrong in a load-bearing way, the prompt was missing the load-bearing piece of context. Point Claude to the new context and ask it to make adjustments.

Try it now

Take the task you identified in Lesson 3 — or pick one now. Hand it to Cowork using the process you just walked through — name the deliverable, the inputs, and any nuance; answer the clarifying questions specifically; steer if it drifts; review the result with your discernment on. The first run is the one that teaches you the most.

What’s next

You've now done it once. In Module 2, you'll start making Cowork yours — keeping the context that worked, the workflows you want repeated, and the expertise your team relies on, so you don't re-supply it every time you start a task.