What you've covered
Loading
The throughline: Cowork goes beyond chat to allow you to delegate real work. Everything else in the course builds on that.
Try it now
Pick one of these to do this week.
- Set up memory. Write a five-sentence global instructions block, or create a project for a stream of work you're already in.
- Schedule a task or run Cowork in the cloud. Take a recurring deliverable and put it on a cadence. Or run Cowork in the cloud (in beta, on eligible plans) so that the next time something comes to mind off-hours, you can hand it off from your phone.
- Install a plugin. Go to Customize → Plugins, install the plugin closest to your role, and run it against this week's version of your work.
- Try Claude in Chrome or M365. Pick the surface that aligns with where most of your real work happens, install it, and use it on one task.
- Share something you built. Share a use case you found valuable, a workflow that produced great results, or a skill you've built with your team. You could be the unlock they need to get more comfortable working with Claude.
Go deeper
A few learning paths worth knowing about:
- AI Fluency: Framework & Foundations(opens in new tab). The foundations of working effectively with AI — prompting, evaluating output, knowing when AI is and isn't the right tool.
- AI Capabilities and Limitations(opens in new tab). A deeper survey of what generative AI tools can do across modalities and surfaces.
- Claude 101(opens in new tab). The companion course on using Claude across all surfaces.
- Claude use-case library(opens in new tab). Filter to Claude Cowork for ideas and inspiration on what to delegate next.