Loading
In this lessonBy the end, you’ll be able to
  • Define Claude Cowork and explain what makes it a different way of working with Claude
  • Understand Cowork as Claude working in your environment — on your files, in your apps, with your tools
  • Tell Chat, Cowork, and Code apart, and know which to reach for when

Introducing Cowork

Loading

Introducing Cowork: Claude Code for the rest of your work

SummaryTranscript

This video introduces Claude Cowork and the type of work it's built to do. Notice how Cowork functions: not as a smarter chatbot, but as a different way of working with Claude entirely.

Key takeaways

  • Cowork is Claude built for the work, not just the answer. It meets you where you work — whether it's local on your machine, cloud apps, or your browser.
  • Cowork is about delegating. Chat is still where you go to think out loud, draft, or ask. Cowork adds something new: the ability to describe an outcome and have Claude plan, execute, and deliver the whole thing.
  • Cowork is built for multi-step, longer-running work. Tasks that span several tools, take a while to complete, and end in a real artifact — Cowork is designed to handle that whole arc end-to-end.
  • You stay in control. Claude shows you its plan before it starts, by default asks before it takes actions that matter (sending, deleting, sharing), and lets you steer at any point.

What Cowork actually is

Cowork is a mode of Claude inside the desktop app where Claude works on tasks alongside you. You point it at a folder on your computer, connect the apps where your work lives (Gmail, Slack, Google Drive, your calendar), and describe what you want done. Claude makes a plan, works through the steps, uses the tools and files it needs, and saves a real deliverable back to your folder. You can also run Cowork in the cloud (in beta, on eligible plans) to start and check on tasks from the web and the Claude mobile app.

The mental model that matters most: Cowork is about delegating, not just chatting. Chat is still incredibly powerful — it's where you'll go to think through problems, draft and refine, brainstorm, ask questions, and have Claude as a sounding board. Cowork doesn't replace any of that. What it adds is something new: the ability to hand Claude an entire piece of work — context-gathering, analysis, file production, tool use — and have it come back completed.

This is the single biggest shift for new Cowork users to make, and it's essential to really get this down. Most people's first instinct — coming from Chat — is to type a question, see what comes back, type a follow-up, and iterate. That works in Cowork too, but you'll get the most out of it when you reach for it for the work you'd normally do yourself, not the work you'd normally ask about.

But the differences between the two go even deeper than this. Mechanically, Chat is turn-by-turn. It can pull from your tools, but you stitch the steps together yourself. It is purpose-built for bounded exchanges and quick thinking. Cowork, on the other hand, sustains a whole piece of work: it pulls from many tools at once, runs through multi-step plans, and returns the finished output. That's the gap uploads to Chat can't fully close.

You can see what makes a great Cowork task below.

Loading

How Cowork works in your environment

Cowork works in your environment. Not adjacent to it.

  • On your files — Claude reads what's in the folder you point it at, writes finished outputs back.
  • In your apps — Claude pulls context from the email, calendar, messaging, drive, CRM you've connected.
  • In your browser — for web tools that don't have a connector, Claude in Chrome reads and acts on the page itself: dashboards, portals, or anything behind a login.
  • With your tools — Claude takes action, not just describes what to do.

Chat vs. Cowork vs. Code

Now that you know what Cowork is, take a moment to see how it fits alongside the other two ways you work with Claude in the desktop app — Chat and Claude Code.

The three modes are built for different shapes of work. Chat is turn-by-turn dialogue — quick exchanges, brainstorming, exploratory thinking, one tool at a time. Cowork is what you've just been reading about: a workspace where Claude reaches across many tools, sustains work over time, and produces finished outputs. Code is a full development environment that runs inside your codebase, with terminal and git access — built for developers writing and shipping software.

The interactive below has two parts: a three-way comparison so you can see all three at a glance, and a six-task challenge that asks you to pick the right mode for each scenario.

Loading

To recap: Chat is for thinking with Claude. Cowork is for delegating to Claude. Code is for building software with Claude. Most knowledge workers will live in Chat and Cowork — and use them for very different things.

Lesson reflection

Think about a task you did recently where the value was in the doing, not just the thinking. Maybe it spanned multiple tools. Maybe it ended in a deliverable you assembled by hand. Maybe it's something you do every week that you'd love to leverage AI to handle for you.

Hold on to that task — you can come back to it in Lesson 3 when you start identifying your own Cowork use cases, and again in Lesson 4 when you delegate your first real task.

What’s next

In the next lesson, you'll get Cowork set up: install the desktop app, point Claude at a working folder, add your first connectors, and learn the permissions model that keeps you in control of what Cowork can do.